# examples

Four vertical demos, each running both agents over one catalog: `retail/` (ACME),
`travel/` (ACME Travel), `telecom/` (ACME Mobile), and `entertainment/` (ACME Tickets).
`python scripts/run_demo.py <vertical>` starts one; each vertical's README lists its ports,
prompts to try on both surfaces, and what it adds to the libraries.

## Layout

| Path | Contents |
|---|---|
| `demo_common/` | Host code the four APIs share: app and middleware (`host.py`), session store (`sessions.py`), storefront routes (`storefront.py`), merchant router (`merchant.py`), memory routes and fixture seeder (`memory.py`), mock-backend helpers (`*_fixtures.py`) |
| `web-shared/` | The npm package the eight web apps import: the API client, the session and turn hooks, the event types (`protocol.ts` mirrors `commerce_common/streaming.py`), the transcript and inspector components, shared primitives and icons, and the two app frames (`storefront/`, `portal/`) |
| `package.json` | The npm workspace: `web-shared` plus every `*/storefront-web` and `*/merchant-web` (`npm ci` installs all of them) |
| `<vertical>/api/` | One FastAPI process: the two mock backends, the two agent configs (`agent_config.py`), the vertical's own routes and presentation extensions, and the merchant router mounted under `/api/merchant` |
| `<vertical>/data/` | The fixtures both backends load, listed in the vertical's README |
| `<vertical>/storefront-web/`, `<vertical>/merchant-web/` | The Next.js apps: this vertical's cards, views, and tokens over `web-shared` |

Sessions, carts, and staged changes live in one process's memory in `demo_common`, so the
examples run one worker.

`web-shared` holds the session, streaming, and rendering plumbing once. Each app holds its
own components: `components/generative/` has one entry per presentation tool, typed by the
app's `lib/types.ts`, so the four frontends are four builds of the same payload schemas
(`shopping_agent/tools/presentation.py`, `merchant_agent/tools/presentation.py`); a
deployment's frontend is a fifth.

## Showcase pages

Every web app serves `/showcase`, which renders each of its components from
`lib/showcase-fixtures.ts`; it needs neither the API nor a key, and `run_demo.py` prints
the storefront's showcase URL when the demo is up. Open it when changing a component.

## Identity

A storefront session starts by naming a profile from `data/users.json` (`POST /api/session`);
a merchant session binds to the one merchant the process serves. Every later request carries
only the session id, in `X-Session-Id`, and the routes read the principal from it.

## Environment variables

| Variable | Effect | Read in | Default |
|---|---|---|---|
| `ANTHROPIC_API_KEY` or `ANTHROPIC_AUTH_TOKEN` | Chat credentials; the environment wins over `<vertical>/.env`, which wins over the repo-root `.env` | `demo_common/host.py` | unset (client credential chain) |
| `COMMERCE_DEMO_AUTH` | `sdk` skips the `.env` files and clears the key variables so the client's credential chain is used; `run_demo.py --federated` sets it | `demo_common/host.py` | unset |
| `DEMO_ALLOWED_HOSTS` | Comma-separated Host values the API answers to besides `localhost` and `127.0.0.1` | `demo_common/host.py` | unset |
| `DEMO_LOG_LEVEL` | `INFO` writes one line per model call; `DEBUG` adds each request and response | `demo_common/host.py` | `INFO` |
| `MERCHANT_REQUIRE_HOST_APPROVAL` | `0` lets an approval typed in chat apply a change; `1` requires the preview card's button | `demo_common/host.py` | `1` |
| `MERCHANT_ANALYSIS_CODE_EXECUTION` | `1` mounts the hosted code execution tool in the retail analysis delegate | `retail/api/agent_config.py` | `0` |
| `MERCHANT_ANALYSIS_MODEL` | The retail analysis delegate's model | `retail/api/agent_config.py` | unset (main model) |
| `NEXT_PUBLIC_API_URL` | Where a web app sends its requests; `run_demo.py` sets it to the port the API came up on | `<app>/lib/api.ts` | `http://localhost:<API_PORT>` |

The API reads its variables at startup; a web app takes the `NEXT_PUBLIC_` values when it
is built or its dev server starts.
